---
description: Perform competitive analysis on companies or products
argument-hint: "<company or product name>"
---

Perform a comprehensive competitive analysis on: $ARGUMENTS

## Analysis Framework

### 1. Company/Product Overview
- What do they do? Core value proposition
- Target market and customer segments
- Company size, funding, key milestones

### 2. Product/Service Analysis
- Key features and capabilities
- Technology stack (if relevant)
- Pricing strategy and tiers
- User experience and reviews

### 3. Market Position
- Market share estimates
- Key competitors
- Competitive advantages (moats)
- Weaknesses and vulnerabilities

### 4. Recent Developments
- Product launches (last 12 months)
- Partnerships and acquisitions
- Leadership changes
- Funding rounds

### 5. Strategic Direction
- Publicly stated roadmap
- Analyst predictions
- Growth trajectory

## Research Approach

Use multiple researcher subagents to cover:
- Company website and official materials
- News and press coverage
- Industry analyst reports
- User reviews and feedback
- Financial information (if public)

## Output Format

Create a report suitable for:
- Executive briefing (1-page summary)
- Detailed analysis (full findings)
- Comparison matrix (vs. competitors)

Save to files/reports/ with clear naming (e.g., competitive_analysis_[company]_[date].txt)
