---
description: Summarize all current research findings
---

Read all research notes in files/research_notes/ and create an executive summary.

## Summary Requirements

### 1. Executive Overview (1 paragraph)
- What was researched
- Key findings at a glance
- Bottom-line takeaway

### 2. Key Insights (Bullet Points)
- Top 5-7 most important findings
- Ranked by significance
- Each insight should be actionable

### 3. Detailed Findings by Topic
For each research note:
- Topic/subtopic covered
- Main findings
- Key sources used

### 4. Contradictions and Uncertainties
- Areas where sources disagreed
- Information that couldn't be verified
- Topics needing more research

### 5. Knowledge Gaps
- Questions that couldn't be answered
- Areas with limited information
- Recommended follow-up research

### 6. Source Quality Assessment
- Most reliable sources found
- Any questionable sources to note
- Overall confidence level

## Output

Create two files:
1. `files/reports/executive_summary_[timestamp].txt` - 1-page summary
2. `files/reports/detailed_findings_[timestamp].txt` - Full analysis

Use the report-writer subagent for professional formatting.
