---
name: pdf
description: Comprehensive PDF manipulation toolkit for extracting text and tables, creating new PDFs, merging/splitting documents, and handling forms. When Claude needs to fill in a PDF form or programmatically process, generate, or analyze PDF documents at scale.
license: Proprietary. LICENSE.txt has complete terms
---

# PDF Processing Guide

## Overview

This guide covers essential PDF processing operations using Python libraries and command-line tools. For advanced features, JavaScript libraries, and detailed examples, see reference.md. If you need to fill out a PDF form, read forms.md and follow its instructions.

## Quick Start

```python
from pypdf import PdfReader, PdfWriter

# Read a PDF
reader = PdfReader("document.pdf")
print(f"Pages: {len(reader.pages)}")

# Extract text
text = ""
for page in reader.pages:
    text += page.extract_text()
```

## Python Libraries

### pypdf - Basic Operations

#### Merge PDFs
```python
from pypdf import PdfWriter, PdfReader

writer = PdfWriter()
for pdf_file in ["doc1.pdf", "doc2.pdf", "doc3.pdf"]:
    reader = PdfReader(pdf_file)
    for page in reader.pages:
        writer.add_page(page)

with open("merged.pdf", "wb") as output:
    writer.write(output)
```

#### Split PDF
```python
reader = PdfReader("input.pdf")
for i, page in enumerate(reader.pages):
    writer = PdfWriter()
    writer.add_page(page)
    with open(f"page_{i+1}.pdf", "wb") as output:
        writer.write(output)
```

#### Extract Metadata
```python
reader = PdfReader("document.pdf")
meta = reader.metadata
print(f"Title: {meta.title}")
print(f"Author: {meta.author}")
print(f"Subject: {meta.subject}")
print(f"Creator: {meta.creator}")
```

#### Rotate Pages
```python
reader = PdfReader("input.pdf")
writer = PdfWriter()

page = reader.pages[0]
page.rotate(90)  # Rotate 90 degrees clockwise
writer.add_page(page)

with open("rotated.pdf", "wb") as output:
    writer.write(output)
```

### pdfplumber - Text and Table Extraction

#### Extract Text with Layout
```python
import pdfplumber

with pdfplumber.open("document.pdf") as pdf:
    for page in pdf.pages:
        text = page.extract_text()
        print(text)
```

#### Extract Tables
```python
with pdfplumber.open("document.pdf") as pdf:
    for i, page in enumerate(pdf.pages):
        tables = page.extract_tables()
        for j, table in enumerate(tables):
            print(f"Table {j+1} on page {i+1}:")
            for row in table:
                print(row)
```

#### Advanced Table Extraction
```python
import pandas as pd

with pdfplumber.open("document.pdf") as pdf:
    all_tables = []
    for page in pdf.pages:
        tables = page.extract_tables()
        for table in tables:
            if table:  # Check if table is not empty
                df = pd.DataFrame(table[1:], columns=table[0])
                all_tables.append(df)

# Combine all tables
if all_tables:
    combined_df = pd.concat(all_tables, ignore_index=True)
    combined_df.to_excel("extracted_tables.xlsx", index=False)
```

### reportlab - Create PDFs

#### Basic PDF Creation
```python
from reportlab.lib.pagesizes import letter
from reportlab.pdfgen import canvas

c = canvas.Canvas("hello.pdf", pagesize=letter)
width, height = letter

# Add text
c.drawString(100, height - 100, "Hello World!")
c.drawString(100, height - 120, "This is a PDF created with reportlab")

# Add a line
c.line(100, height - 140, 400, height - 140)

# Save
c.save()
```

#### Create PDF with Multiple Pages
```python
from reportlab.lib.pagesizes import letter
from reportlab.platypus import SimpleDocTemplate, Paragraph, Spacer, PageBreak
from reportlab.lib.styles import getSampleStyleSheet

doc = SimpleDocTemplate("report.pdf", pagesize=letter)
styles = getSampleStyleSheet()
story = []

# Add content
title = Paragraph("Report Title", styles['Title'])
story.append(title)
story.append(Spacer(1, 12))

body = Paragraph("This is the body of the report. " * 20, styles['Normal'])
story.append(body)
story.append(PageBreak())

# Page 2
story.append(Paragraph("Page 2", styles['Heading1']))
story.append(Paragraph("Content for page 2", styles['Normal']))

# Build PDF
doc.build(story)
```

## Command-Line Tools

### pdftotext (poppler-utils)
```bash
# Extract text
pdftotext input.pdf output.txt

# Extract text preserving layout
pdftotext -layout input.pdf output.txt

# Extract specific pages
pdftotext -f 1 -l 5 input.pdf output.txt  # Pages 1-5
```

### qpdf
```bash
# Merge PDFs
qpdf --empty --pages file1.pdf file2.pdf -- merged.pdf

# Split pages
qpdf input.pdf --pages . 1-5 -- pages1-5.pdf
qpdf input.pdf --pages . 6-10 -- pages6-10.pdf

# Rotate pages
qpdf input.pdf output.pdf --rotate=+90:1  # Rotate page 1 by 90 degrees

# Remove password
qpdf --password=mypassword --decrypt encrypted.pdf decrypted.pdf
```

### pdftk (if available)
```bash
# Merge
pdftk file1.pdf file2.pdf cat output merged.pdf

# Split
pdftk input.pdf burst

# Rotate
pdftk input.pdf rotate 1east output rotated.pdf
```

## Common Tasks

### Extract Text from Scanned PDFs
```python
# Requires: pip install pytesseract pdf2image
import pytesseract
from pdf2image import convert_from_path

# Convert PDF to images
images = convert_from_path('scanned.pdf')

# OCR each page
text = ""
for i, image in enumerate(images):
    text += f"Page {i+1}:\n"
    text += pytesseract.image_to_string(image)
    text += "\n\n"

print(text)
```

### Add Watermark
```python
from pypdf import PdfReader, PdfWriter

# Create watermark (or load existing)
watermark = PdfReader("watermark.pdf").pages[0]

# Apply to all pages
reader = PdfReader("document.pdf")
writer = PdfWriter()

for page in reader.pages:
    page.merge_page(watermark)
    writer.add_page(page)

with open("watermarked.pdf", "wb") as output:
    writer.write(output)
```

### Extract Images
```bash
# Using pdfimages (poppler-utils)
pdfimages -j input.pdf output_prefix

# This extracts all images as output_prefix-000.jpg, output_prefix-001.jpg, etc.
```

### Password Protection
```python
from pypdf import PdfReader, PdfWriter

reader = PdfReader("input.pdf")
writer = PdfWriter()

for page in reader.pages:
    writer.add_page(page)

# Add password
writer.encrypt("userpassword", "ownerpassword")

with open("encrypted.pdf", "wb") as output:
    writer.write(output)
```

## Quick Reference

| Task | Best Tool | Command/Code |
|------|-----------|--------------|
| Merge PDFs | pypdf | `writer.add_page(page)` |
| Split PDFs | pypdf | One page per file |
| Extract text | pdfplumber | `page.extract_text()` |
| Extract tables | pdfplumber | `page.extract_tables()` |
| Create PDFs | reportlab | Canvas or Platypus |
| Command line merge | qpdf | `qpdf --empty --pages ...` |
| OCR scanned PDFs | pytesseract | Convert to image first |
| Fill PDF forms | pdf-lib or pypdf (see forms.md) | See forms.md |

## Next Steps

- For advanced pypdfium2 usage, see reference.md
- For JavaScript libraries (pdf-lib), see reference.md
- If you need to fill out a PDF form, follow the instructions in forms.md
- For troubleshooting guides, see reference.md
